# The MCP Registry
Source: https://modelcontextprotocol.io/registry/about

> [!NOTE]
>
> The MCP Registry is currently in preview. Breaking changes or data resets may occur before general availability. If you encounter any issues, please report them on [GitHub](https://github.com/modelcontextprotocol/registry/issues).

The MCP Registry is the official centralized metadata repository for publicly accessible MCP servers, backed by major trusted contributors to the MCP ecosystem such as Anthropic, GitHub, PulseMCP, and Microsoft.

The MCP Registry provides:

* A single place for server creators to publish metadata about their servers
* Namespace management through DNS verification
* A REST API for MCP clients and aggregators to discover available servers
* Standardized installation and configuration information

Server metadata is stored in a standardized [`server.json` format](https://github.com/modelcontextprotocol/registry/blob/main/docs/reference/server-json/draft/server.schema.json), which contains:

* The server's unique name (e.g., `io.github.user/server-name`)
* Where to locate the server (e.g., npm package name, remote server URL)
* Execution instructions (e.g., command-line args, env vars)
* Other discovery data (e.g., description, server capabilities)

## The MCP Registry Ecosystem

The MCP Registry is part of an ecosystem that looks something like:

![The MCP Registry ecosystem](https://mintcdn.com/mcp/TuKtsYL1h-25zu1M/registry/ecosystem-diagram.excalidraw.svg?fit=max\&auto=format\&n=TuKtsYL1h-25zu1M\&q=85\&s=7e700f8b72398e303666dfe17ed3d25b)

### Relationship with Package Registries

Package registries — such as npm, PyPI, and Docker Hub — host packages with code and binaries.

The MCP Registry hosts metadata that points to those packages.

For example, a `weather-mcp` package could be hosted on npm, and metadata in the MCP Registry could map the "weather v1.2.0" server to `npm:weather-mcp`.

The [Package Types guide](./package-types) lists the supported package types and registries. More package registries may be supported in the future based on community demand. If you are interested in building support for a package registry, please [open an issue](https://github.com/modelcontextprotocol/registry).

### Relationship with Server Developers

The MCP Registry supports both open-source and closed-source servers. Server developers can publish their server's metadata to the registry as long as the server's installation method is publicly available (e.g., an npm package or a Docker image on a public registry) *or* the server itself is publicly accessible (e.g., a remote server that is not restricted to private networks).

The MCP Registry **does not** support private servers. Private servers are those that are only accessible to a narrow set of users. For example, servers published on a private network (like `mcp.acme-corp.internal`) or on private package registries (e.g. `npx -y @acme/mcp --registry https://artifactory.acme-corp.internal/npm`). If you want to publish private servers, we recommend that you host your own private MCP registry and add them there.

### Relationship with Downstream Aggregators

The MCP Registry is intended to be consumed primarily by downstream aggregators, such as MCP server marketplaces.

The metadata hosted by the MCP Registry is deliberately unopinionated. Downstream aggregators can provide curation or additional metadata such as community ratings.

We expect that downstream aggregators will use the MCP Registry API to pull new metadata on a regular but infrequent basis (for example, once per hour). See the [MCP Registry Aggregators guide](./registry-aggregators) for more information.

### Relationship with Other MCP Registries

In addition to a public REST API, the MCP Registry defines an [OpenAPI spec](https://github.com/modelcontextprotocol/registry/blob/main/docs/reference/api/openapi.yaml) that other MCP registries can implement in order to provide a standardized interface for MCP host applications.

We expect that many downstream aggregators will implement this interface. Private MCP registries can implement it as well to benefit from existing host application support.

Note that the official MCP Registry codebase is **not** designed for self-hosting, and the registry maintainers cannot provide support for this use case. If you choose to fork it, you would need to maintain and operate it independently.

### Relationship with MCP Host Applications

The MCP Registry is not intended to be directly consumed by host applications. Instead, host applications should consume other MCP registries, such as downstream marketplaces, via a REST API conforming to the official MCP Registry's OpenAPI spec.

## Trust and Security

### Verifying Server Authenticity

The MCP Registry uses namespace authentication to ensure that servers come from their claimed sources. Server names follow a reverse DNS format (like `io.github.username/server` or `com.example/server`) that ties them to verified GitHub accounts or domains.

This namespace system ensures that only the legitimate owner of a GitHub account or domain can publish servers under that namespace, providing trust and accountability in the ecosystem. For details on authentication methods, see the [Authentication guide](./authentication).

### Security Scanning

The MCP Registry delegates security scanning to:

* **Underlying package registries** — npm, PyPI, Docker Hub, and other package registries perform their own security scanning and vulnerability detection.
* **Downstream aggregators** — MCP Registry aggregators and marketplaces can implement additional security checks, ratings, or curation.

The MCP Registry focuses on namespace authentication and metadata hosting, while relying on the broader ecosystem for security scanning of actual server code.

### Spam Prevention

The MCP Registry uses multiple mechanisms to prevent spam:

* **Namespace authentication requirements** — Publishers must verify ownership of their namespace through GitHub, DNS, or HTTP challenges, preventing arbitrary spam submissions.
* **Character limits and validation** — Free-form fields have strict character limits and regex validation to prevent abuse.
* **Manual takedown** — The registry maintainers can manually remove spam or malicious servers. See the [Moderation Policy](./moderation-policy) for details on what content is removed.

Future spam prevention measures under consideration include stricter rate limiting, AI-based spam detection, and community reporting capabilities.