# How to Authenticate When Publishing to the Official MCP Registry
Source: https://modelcontextprotocol.io/registry/authentication

> [!NOTE]
>
> The MCP Registry is currently in preview. Breaking changes or data resets may occur before general availability. If you encounter any issues, please report them on [GitHub](https://github.com/modelcontextprotocol/registry/issues).

You must authenticate before publishing to the official MCP Registry. The MCP Registry supports different authentication methods. Which authentication method you choose determines the namespace of your server's name.

If you choose GitHub-based authentication, your server's name in `server.json` **MUST** be of the form `io.github.username/*` (or `io.github.orgname/*`). For example, `io.github.alice/weather-server`.

If you choose domain-based authentication, your server's name in `server.json` **MUST** be of the form `com.example.*/*`, where `com.example` is the reverse-DNS form of your domain name. For example, `io.modelcontextprotocol/everything`.

| Authentication | Name Format | Example Name |
| - | - | - |
| GitHub-based | `io.github.username/*` or `io.github.orgname/*` | `io.github.alice/weather-server` |
| domain-based | `com.example.*/*` | `io.modelcontextprotocol/everything` |

## GitHub Authentication

GitHub authentication uses an OAuth flow initiated by the `mcp-publisher` CLI tool.

To perform GitHub authentication, navigate to your server project directory and run:

```bash theme={null}
mcp-publisher login github
```

You should see output like:

```text Output theme={null}
Logging in with github...

To authenticate, please:
1. Go to: https://github.com/login/device
2. Enter code: ABCD-1234
3. Authorize this application
Waiting for authorization...
```

Visit the link, follow the prompts, and enter the authorization code that was printed in the terminal (e.g., `ABCD-1234` in the above output). Once complete, go back to the terminal, and you should see output like:

```text Output theme={null}
Successfully authenticated!
✓ Successfully logged in
```

### Personal vs. organization namespaces

GitHub authentication always grants your personal namespace, `io.github.<your-username>/*`.

To publish under an **organization** namespace (`io.github.<orgname>/*`), you must be an **Owner** of that organization. Ordinary org membership is no longer sufficient: the registry checks your membership role and only grants the org namespace to admins. This prevents anyone who merely belongs to an org from publishing — or overwriting — servers under the org's name.

> [!WARNING]
>
> **`mcp-publisher login github` cannot currently publish to an organization namespace.**
>
> The interactive device flow authenticates against a GitHub App, and GitHub App user tokens cannot read organization memberships — GitHub returns an empty list, so the registry sees no organizations you own and grants only your personal namespace. This affects everyone, regardless of your role in the organization or whether your membership is public. Tracking issue: [#1468](https://github.com/modelcontextprotocol/registry/issues/1468).
>
> To publish an organization server today, use one of the two paths that can prove your organization role:
>
> * **[GitHub Actions](./github-actions)** — publishes via OIDC, which is unaffected.
> * **A Personal Access Token** — `mcp-publisher login github --token <YOUR_TOKEN>`, meeting the requirements below.

If you authenticate with a Personal Access Token (in CI, or to work around the limitation above), the token must let the registry read your organization role. A token that can't will still publish to your personal namespace, but org publishing will be silently unavailable. The exact requirement depends on the token type:

* **Classic PAT**: grant the `read:org` scope.
* **Fine-grained PAT**: grant the **Organization permissions → Members → Read-only** permission (the fine-grained equivalent of `read:org`). Without it, GitHub returns no organization membership for the token and you'll get your personal namespace only. Note that a fine-grained PAT is bound to a single resource owner, so it can only see the organization it was created for.

Either way the token needs **no** repository scopes — the registry never reads or writes your code.

## DNS Authentication

DNS authentication is a domain-based authentication method that relies on a DNS TXT record.

> [!WARNING]
>
> The TXT record must be placed on the **apex** of your domain (e.g. `example.com`), **not** under a selector like `_mcp-auth.example.com` or `_mcp-registry.example.com`. MCP DNS auth follows SPF-style placement (apex), not DKIM-style (selector). If you put the record under a selector, the registry will not see it and authentication will fail with a generic signature error.
>
> If you rotate keys, also remember to remove the previous TXT record from the apex — a stale record left behind will be tried first and cause verification to fail.

To perform DNS authentication using the `mcp-publisher` CLI tool, run the following commands in your server project directory to generate a TXT record based on a public/private key pair:

> [!NOTE]
>
> The Ed25519 codepath requires **OpenSSL 3.0 or later**. macOS ships with LibreSSL by default (the system `openssl` binary), which does not implement Ed25519 in `genpkey` and fails with `Algorithm Ed25519 not found`. On macOS, install OpenSSL 3 (`brew install openssl@3`) and invoke it explicitly — for example, replace `openssl` with `/opt/homebrew/opt/openssl@3/bin/openssl` (Apple Silicon) or `/usr/local/opt/openssl@3/bin/openssl` (Intel) in the commands below. The ECDSA P-384 codepath works on LibreSSL.

```bash Ed25519 theme={null}
MY_DOMAIN="example.com"

# Generate public/private key pair using Ed25519
openssl genpkey -algorithm Ed25519 -out key.pem

# Generate TXT record
PUBLIC_KEY="$(openssl pkey -in key.pem -pubout -outform DER | tail -c 32 | base64)"
echo "${MY_DOMAIN}. IN TXT \"v=MCPv1; k=ed25519; p=${PUBLIC_KEY}\""
```

```bash ECDSA P-384 theme={null}
MY_DOMAIN="example.com"

# Generate public/private key pair using ECDSA P-384
openssl genpkey -algorithm EC -pkeyopt ec_paramgen_curve:secp384r1 -out key.pem

# Generate TXT record
PUBLIC_KEY="$(openssl ec -in key.pem -text -noout -conv_form compressed | grep -A4 "pub:" | tail -n +2 | tr -d ' :\n' | xxd -r -p | base64)"
echo "${MY_DOMAIN}. IN TXT \"v=MCPv1; k=ecdsap384; p=${PUBLIC_KEY}\""
```

```bash Google KMS theme={null}
MY_DOMAIN="example.com"
MY_PROJECT="myproject"
MY_KEYRING="mykeyring"
MY_KEY_NAME="mykey"

# Log in using gcloud CLI (https://cloud.google.com/sdk/docs/install)
gcloud auth login

# Set default project
gcloud config set project "${MY_PROJECT}"

# Create a keyring in your project
gcloud kms keyrings create "${MY_KEYRING}" --location global

# Create an Ed25519 signing key
gcloud kms keys create "${MY_KEY_NAME}" --default-algorithm=ec-sign-ed25519 --purpose=asymmetric-signing --keyring="${MY_KEYRING}" --location=global

# Enable Application Default Credentials (ADC) so the publisher tool can sign
gcloud auth application-default login

# Attempt login to show the public key
mcp-publisher login dns google-kms --domain="${MY_DOMAIN}" --resource="projects/${MY_PROJECT}/locations/global/keyRings/${MY_KEYRING}/cryptoKeys/${MY_KEY_NAME}/cryptoKeyVersions/1"

# Copy the "Expected proof record":
# ${MY_DOMAIN}. IN TXT "v=MCPv1; k=ed25519; p=${PUBLIC_KEY}"
```

```bash Azure Key Vault theme={null}
MY_DOMAIN="example.com"
MY_SUBSCRIPTION="subscription name or ID"
MY_RESOURCE_GROUP="MyResourceGroup"
MY_KEY_VAULT="MyKeyVault"
MY_KEY_NAME="MyKey"

# Log in using Azure CLI (https://learn.microsoft.com/en-us/cli/azure/install-azure-cli)
az login

# Set default subscription
az account set --subscription "${MY_SUBSCRIPTION}"

# Create a resource group
az group create --location westus --resource-group "${MY_RESOURCE_GROUP}"

# Create a key vault
az keyvault create --name "${MY_KEY_VAULT}" --location westus --resource-group "${MY_RESOURCE_GROUP}"

# Create an ECDSA P-384 signing key
az keyvault key create --name "${MY_KEY_NAME}" --vault-name "${MY_KEY_VAULT}" --curve P-384

# Attempt login to show the public key
mcp-publisher login dns azure-key-vault --domain="${MY_DOMAIN}" --vault "${MY_KEY_VAULT}" --key "${MY_KEY_NAME}"

# Copy the "Expected proof record":
# ${MY_DOMAIN}. IN TXT "v=MCPv1; k=ecdsap384; p=${PUBLIC_KEY}"
```

Then add the TXT record using your DNS provider's control panel. It may take several minutes for the TXT record to propagate. After the TXT record has propagated, log in using the `mcp-publisher login` command:

```bash Ed25519 theme={null}
MY_DOMAIN="example.com"

PRIVATE_KEY="$(openssl pkey -in key.pem -noout -text | grep -A3 "priv:" | tail -n +2 | tr -d ' :\n')"
mcp-publisher login dns --domain "${MY_DOMAIN}" --private-key "${PRIVATE_KEY}"
```

```bash ECDSA P-384 theme={null}
MY_DOMAIN="example.com"

PRIVATE_KEY="$(openssl ec -in key.pem -noout -text | grep -A4 "priv:" | tail -n +2 | tr -d ' :\n')"
mcp-publisher login dns --algorithm ecdsap384 --domain "${MY_DOMAIN}" --private-key "${PRIVATE_KEY}"
```

```bash Google KMS theme={null}
MY_DOMAIN="example.com"
MY_PROJECT="myproject"
MY_KEYRING="mykeyring"
MY_KEY_NAME="mykey"

mcp-publisher login dns google-kms --domain="${MY_DOMAIN}" --resource="projects/${MY_PROJECT}/locations/global/keyRings/${MY_KEYRING}/cryptoKeys/${MY_KEY_NAME}/cryptoKeyVersions/1"
```

```bash Azure Key Vault theme={null}
MY_DOMAIN="example.com"
MY_KEY_VAULT="MyKeyVault"
MY_KEY_NAME="MyKey"

mcp-publisher login dns azure-key-vault --domain="${MY_DOMAIN}" --vault "${MY_KEY_VAULT}" --key "${MY_KEY_NAME}"
```

## HTTP Authentication

HTTP authentication is a domain-based authentication method that relies on a `/.well-known/mcp-registry-auth` file hosted on your domain. For example, `https://example.com/.well-known/mcp-registry-auth`.

To perform HTTP authentication using the `mcp-publisher` CLI tool, run the following commands in your server project directory to generate an `mcp-registry-auth` file based on a public/private key pair:

> [!NOTE]
>
> As with DNS authentication, the Ed25519 codepath requires **OpenSSL 3.0 or later**. macOS's system LibreSSL does not support Ed25519 in `genpkey`. See the note in the [DNS Authentication](#dns-authentication) section for the macOS workaround.

```bash Ed25519 theme={null}
# Generate public/private key pair using Ed25519
openssl genpkey -algorithm Ed25519 -out key.pem

# Generate mcp-registry-auth file
PUBLIC_KEY="$(openssl pkey -in key.pem -pubout -outform DER | tail -c 32 | base64)"
echo "v=MCPv1; k=ed25519; p=${PUBLIC_KEY}" > mcp-registry-auth
```

```bash ECDSA P-384 theme={null}
# Generate public/private key pair using ECDSA P-384
openssl genpkey -algorithm EC -pkeyopt ec_paramgen_curve:secp384r1 -out key.pem

# Generate mcp-registry-auth file
PUBLIC_KEY="$(openssl ec -in key.pem -text -noout -conv_form compressed | grep -A4 "pub:" | tail -n +2 | tr -d ' :\n' | xxd -r -p | base64)"
echo "v=MCPv1; k=ecdsap384; p=${PUBLIC_KEY}" > mcp-registry-auth
```

```bash Google KMS theme={null}
MY_DOMAIN="example.com"
MY_PROJECT="myproject"
MY_KEYRING="mykeyring"
MY_KEY_NAME="mykey"

# Log in using gcloud CLI (https://cloud.google.com/sdk/docs/install)
gcloud auth login

# Set default project
gcloud config set project "${MY_PROJECT}"

# Create a keyring in your project
gcloud kms keyrings create "${MY_KEYRING}" --location global

# Create an Ed25519 signing key
gcloud kms keys create "${MY_KEY_NAME}" --default-algorithm=ec-sign-ed25519 --purpose=asymmetric-signing --keyring="${MY_KEYRING}" --location=global

# Enable Application Default Credentials (ADC) so the publisher tool can sign
gcloud auth application-default login

# Attempt login to show the public key
mcp-publisher login http google-kms --domain="${MY_DOMAIN}" --resource="projects/${MY_PROJECT}/locations/global/keyRings/${MY_KEYRING}/cryptoKeys/${MY_KEY_NAME}/cryptoKeyVersions/1"

# Copy the "Expected proof record" to `./mcp-registry-auth`:
# v=MCPv1; k=ed25519; p=${PUBLIC_KEY}
```

```bash Azure Key Vault theme={null}
MY_DOMAIN="example.com"
MY_SUBSCRIPTION="subscription name or ID"
MY_RESOURCE_GROUP="MyResourceGroup"
MY_KEY_VAULT="MyKeyVault"
MY_KEY_NAME="MyKey"

# Log in using Azure CLI (https://learn.microsoft.com/en-us/cli/azure/install-azure-cli)
az login

# Set default subscription
az account set --subscription "${MY_SUBSCRIPTION}"

# Create a resource group
az group create --location westus --resource-group "${MY_RESOURCE_GROUP}"

# Create a key vault
az keyvault create --name "${MY_KEY_VAULT}" --location westus --resource-group "${MY_RESOURCE_GROUP}"

# Create an ECDSA P-384 signing key
az keyvault key create --name "${MY_KEY_NAME}" --vault-name "${MY_KEY_VAULT}" --curve P-384

# Attempt login to show the public key
mcp-publisher login http azure-key-vault --domain="${MY_DOMAIN}" --vault "${MY_KEY_VAULT}" --key "${MY_KEY_NAME}"

# Copy the "Expected proof record" to `./mcp-registry-auth`:
# v=MCPv1; k=ecdsap384; p=${PUBLIC_KEY}
```

Then host the `mcp-registry-auth` file at `/.well-known/mcp-registry-auth` on your domain. After the file is hosted, log in using the `mcp-publisher login` command:

```bash Ed25519 theme={null}
MY_DOMAIN="example.com"
PRIVATE_KEY="$(openssl pkey -in key.pem -noout -text | grep -A3 "priv:" | tail -n +2 | tr -d ' :\n')"
mcp-publisher login http --domain "${MY_DOMAIN}" --private-key "${PRIVATE_KEY}"
```

```bash ECDSA P-384 theme={null}
MY_DOMAIN="example.com"
PRIVATE_KEY="$(openssl ec -in key.pem -noout -text | grep -A4 "priv:" | tail -n +2 | tr -d ' :\n')"
mcp-publisher login http --algorithm ecdsap384 --domain "${MY_DOMAIN}" --private-key "${PRIVATE_KEY}"
```

```bash Google KMS theme={null}
MY_DOMAIN="example.com"
MY_PROJECT="myproject"
MY_KEYRING="mykeyring"
MY_KEY_NAME="mykey"

mcp-publisher login http google-kms --domain="${MY_DOMAIN}" --resource="projects/${MY_PROJECT}/locations/global/keyRings/${MY_KEYRING}/cryptoKeys/${MY_KEY_NAME}/cryptoKeyVersions/1"
```

```bash Azure Key Vault theme={null}
MY_DOMAIN="example.com"
MY_KEY_VAULT="MyKeyVault"
MY_KEY_NAME="MyKey"

mcp-publisher login http azure-key-vault --domain="${MY_DOMAIN}" --vault "${MY_KEY_VAULT}" --key "${MY_KEY_NAME}"
```

### Troubleshooting failed HTTP verification

The Registry fetches your verification file from its own infrastructure when you run `mcp-publisher login http`, so a `curl` that succeeds on your machine does not prove that login will work. The Registry itself must be able to reach the endpoint.

> [!WARNING]
>
> If the Registry cannot use the endpoint, login fails with `token exchange failed with status 401` even though the file is served correctly to every other client.

The fetch is a plain HTTPS request with these properties:

| Property | Requirement |
| - | - |
| Request | `GET https://<domain>/.well-known/mcp-registry-auth`, sent with `Accept: text/plain` and `User-Agent: mcp-registry/1.0` |
| Status | `200 OK`. Redirects are not followed, so a `3xx` fails verification |
| Body | the proof record, at most 4096 bytes. Surrounding whitespace is ignored |
| Timeout | 10 seconds for the whole request |
| Origin | the hosted Registry runs on Google Cloud, so the request arrives from Google Cloud addresses rather than a fixed address you can allowlist per request |

Because the request originates from cloud infrastructure rather than a browser on a residential network, the usual causes of failure are edge rules that block it:

* a WAF, bot-management, or "under attack" rule that challenges or blocks non-browser clients
* a geo-block or IP allowlist that excludes Google Cloud address ranges
* an `AAAA` (IPv6) record pointing at an address that is not reachable. Verification fails if none of the domain's public addresses can be reached, even when IPv4 works in a browser
* a `301`/`302` redirect to another host or path, which the Registry does not follow
* `/.well-known/mcp-registry-auth` answering `200 OK` with an HTML error page instead of the proof record

To see what the Registry sees, request the file the same way it does, ideally from a network other than your own:

```bash theme={null}
curl -sS -o - -w '\n%{http_code}\n' \
  -H 'Accept: text/plain' \
  -A 'mcp-registry/1.0' \
  https://example.com/.well-known/mcp-registry-auth
```

The response body must be the proof record printed by the login command (`v=MCPv1; k=...; p=...`). When the Registry cannot use the endpoint, the login error carries the Registry's own fetch failure, such as `dial tcp <ip>:443: i/o timeout`, `HTTP 403: failed to fetch key from ...`, or `HTTP 301: failed to fetch key from ...`. Allow plain HTTPS clients through for `/.well-known/mcp-registry-auth`, serve the path without redirects, then retry.

Addresses that resolve to loopback, private, link-local, or carrier-grade NAT ranges are refused by design, so the endpoint must be reachable at a public address.

## Troubleshooting DNS and HTTP authentication

If `mcp-publisher login dns` or `login http` fails, check the published proof record before changing keys or retrying. A fetch failure and a signature mismatch have different causes; read the detailed error returned by the Registry.

### Compare the "Expected proof record" against what is actually published

Each login invocation prints an `Expected proof record:` line, for example:

```text Output theme={null}
Expected proof record:
v=MCPv1; k=ed25519; p=CmELkdW27Q+pySZRD1ezkXAG/SbeDhGWAjtuKKMKixg=
```

Check that the algorithm (`k=`) and public key (`p=`) in the published MCPv1 record match the current login command's output. Rerun the login command after rotating a key so you compare against the freshly derived public key. For HTTP verification, surrounding whitespace and trailing newlines are trimmed; their presence alone does not cause a signature mismatch. Avoid editing or wrapping the public-key data itself.

When a signature does not match, the Registry's error includes fingerprints of the published keys it tried. Compare these with the key you intended to publish to help identify a stale record or a mismatch between the private key and published public key.

### DNS: verify the TXT record before logging in

Confirm an MCPv1 TXT record is published at the exact domain passed to `--domain`, rather than at a selector such as `_mcp-auth.<domain>`:

```bash theme={null}
dig TXT example.com +short
# Expect a record like:
# "v=MCPv1; k=ed25519; p=CmELkdW27Q+pySZRD1ezkXAG/SbeDhGWAjtuKKMKixg="
```

If no MCPv1 record appears, check the DNS provider's record name and value, then allow for DNS propagation and cached responses after correcting it. If `dig TXT _mcp-auth.example.com +short` returns the proof record but `dig TXT example.com +short` does not, it is published at the wrong name (see the apex warning above).

When the Registry finds a well-formed MCPv1 record at a known wrong selector (`_mcp-auth.<domain>` or `_mcp-registry.<domain>`) but none at the requested domain, it returns a specific error identifying the misplaced record.

The Registry tries all valid published MCP keys; a different key in another TXT record does not take precedence over the correct one. Ensure at least one record contains the public key for the private key used by the login command. Remove retired MCP authentication records when they are no longer needed, while preserving keys still in use and TXT records for other services.

### HTTP: verify the well-known endpoint before logging in

Follow [Troubleshooting failed HTTP verification](#troubleshooting-failed-http-verification) for the exact request, timeout, response-size limit, redirect policy, and network requirements. A successful request from your own machine does not establish that the Registry can reach the endpoint.

### Confirm the algorithm matches the key

The `--algorithm` flag (default `ed25519`) must match the algorithm declared in the published proof record's `k=` field. Signing an Ed25519 timestamp against an `ecdsap384` proof record (or vice versa) fails verification. If you regenerated the keypair with a different algorithm than what is published, update the TXT record or the `mcp-registry-auth` file before retrying.