# Frequently Asked Questions
Source: https://modelcontextprotocol.io/registry/faq

> [!NOTE]
>
> The MCP Registry is currently in preview. Breaking changes or data resets may occur before general availability. If you encounter any issues, please report them on [GitHub](https://github.com/modelcontextprotocol/registry/issues).

## General

### What is the difference between "Official MCP Registry", "MCP Registry", "MCP registry", "MCP Registry API", etc?

* "MCP Registry API" — An API that implements the [OpenAPI spec](https://github.com/modelcontextprotocol/registry/blob/main/docs/reference/api/openapi.yaml) defined by the MCP Registry.
* "Official MCP Registry API" — The REST API served at `https://registry.modelcontextprotocol.io`, which is a superset of the MCP Registry API. Its OpenAPI spec can be downloaded from [https://registry.modelcontextprotocol.io/openapi.yaml](https://registry.modelcontextprotocol.io/openapi.yaml).
* "MCP registry" — A third-party service that provides an MCP Registry API.
* "Official MCP Registry" (or "The MCP Registry") — The service that lives at `https://registry.modelcontextprotocol.io`.

### Can I delete/unpublish my server?

Yes, you can change your server's status to `deleted` using the `mcp-publisher status` command:

```bash theme={null}
# Delete a specific version
mcp-publisher status --status deleted --message "No longer maintained" \
  io.github.my-username/my-server 1.0.0

# Delete all versions
mcp-publisher status --status deleted --all-versions --message "Project archived" \
  io.github.my-username/my-server
```

Deleted servers are hidden from default API listings but can still be retrieved with `include_deleted=true`. You can restore a deleted server by setting its status back to `active`.

**Note**: Server metadata is never permanently removed from the registry. The `deleted` status hides the server from discovery but preserves the historical record.

### How do I update my server metadata?

Submit a new `server.json` with a unique version string. Once published, version metadata is immutable (similar to npm).

### Can I add custom metadata when publishing?

Yes, custom metadata under `_meta.io.modelcontextprotocol.registry/publisher-provided` is preserved when publishing to the registry. This allows you to include custom metadata specific to your publishing process.

> [!WARNING]
>
> There is a 4KB size limit (4096 bytes of JSON). Publishing will fail if this limit is exceeded.

## Reporting Issues

### What if I need to report a spam or malicious server?

1. Report it as abuse to the underlying package registry (e.g. NPM, PyPI, DockerHub, etc.); and
2. Raise a GitHub issue on the registry repo with a title beginning `Abuse report: `

### What if I need to report a security vulnerability in the registry itself?

Follow [the MCP community SECURITY.md](https://github.com/modelcontextprotocol/.github/blob/main/SECURITY.md).