# How to Automate Publishing with GitHub Actions
Source: https://modelcontextprotocol.io/registry/github-actions

> [!NOTE]
>
> The MCP Registry is currently in preview. Breaking changes or data resets may occur before general availability. If you encounter any issues, please report them on [GitHub](https://github.com/modelcontextprotocol/registry/issues).

## Step 1: Create a Workflow File

In your server project directory, create a `.github/workflows/publish-mcp.yml` file. Here is an example for npm-based local server, but the MCP Registry publishing steps are the same for all package types:

The examples pin `mcp-publisher` to a specific release and verify its Sigstore
bundle before extracting it. When upgrading, update `MCP_PUBLISHER_VERSION` to
the intended release tag deliberately; do not switch back to the mutable
`releases/latest` URL.

```yaml OIDC authentication (recommended) theme={null}
name: Publish to MCP Registry

on:
  push:
    tags: ["v*"] # Triggers on version tags like v1.0.0

jobs:
  publish:
    runs-on: ubuntu-latest
    permissions:
      id-token: write # Required for OIDC authentication
      contents: read
    env:
      MCP_PUBLISHER_VERSION: v1.8.1

    steps:
      - name: Checkout code
        uses: actions/checkout@v5

      ### Publish underlying npm package:

      - name: Set up Node.js
        uses: actions/setup-node@v5
        with:
          node-version: "lts/*"

      - name: Install dependencies
        run: npm ci

      - name: Run tests
        run: npm run test --if-present

      - name: Build package
        run: npm run build --if-present

      - name: Publish package to npm
        run: npm publish
        env:
          NODE_AUTH_TOKEN: ${{ secrets.NPM_TOKEN }}

      ### Publish MCP server:

      - name: Install cosign
        uses: sigstore/cosign-installer@6f9f17788090df1f26f669e9d70d6ae9567deba6 # v4.1.2

      - name: Download and verify mcp-publisher
        run: |
          set -euo pipefail
          os="$(uname -s | tr '[:upper:]' '[:lower:]')"
          arch="$(uname -m | sed 's/x86_64/amd64/;s/aarch64/arm64/')"
          archive="mcp-publisher_${os}_${arch}.tar.gz"
          base_url="https://github.com/modelcontextprotocol/registry/releases/download/${MCP_PUBLISHER_VERSION}"

          curl --fail --location --silent --show-error --output "$archive" "$base_url/$archive"
          curl --fail --location --silent --show-error --output "$archive.sigstore.json" "$base_url/$archive.sigstore.json"
          cosign verify-blob \
            --bundle "$archive.sigstore.json" \
            --certificate-identity "https://github.com/modelcontextprotocol/registry/.github/workflows/release.yml@refs/tags/${MCP_PUBLISHER_VERSION}" \
            --certificate-oidc-issuer "https://token.actions.githubusercontent.com" \
            "$archive"
          tar xzf "$archive" mcp-publisher
          rm -f "$archive" "$archive.sigstore.json"

      - name: Authenticate to MCP Registry
        run: ./mcp-publisher login github-oidc

      # Optional:
      # - name: Set version in server.json
      #   run: |
      #     VERSION=${GITHUB_REF#refs/tags/v}
      #     jq --arg v "$VERSION" '.version = $v' server.json > server.tmp && mv server.tmp server.json

      - name: Publish server to MCP Registry
        run: ./mcp-publisher publish
```

```yaml PAT authentication theme={null}
name: Publish to MCP Registry

on:
  push:
    tags: ["v*"] # Triggers on version tags like v1.0.0

jobs:
  publish:
    runs-on: ubuntu-latest
    # Source MCP_GITHUB_TOKEN from a protected Environment, not a plain repo
    # secret, and restrict that environment to your default branch / release
    # tags. See "Securing your registry token in CI" below for why this matters.
    environment: mcp-registry-publish
    permissions:
      contents: read
    env:
      MCP_PUBLISHER_VERSION: v1.8.1

    steps:
      - name: Checkout code
        uses: actions/checkout@v5

      ### Publish underlying npm package:

      - name: Set up Node.js
        uses: actions/setup-node@v5
        with:
          node-version: "lts/*"

      - name: Install dependencies
        run: npm ci

      - name: Run tests
        run: npm run test --if-present

      - name: Build package
        run: npm run build --if-present

      - name: Publish package to npm
        run: npm publish
        env:
          NODE_AUTH_TOKEN: ${{ secrets.NPM_TOKEN }}

      ### Publish MCP server:

      - name: Install cosign
        uses: sigstore/cosign-installer@6f9f17788090df1f26f669e9d70d6ae9567deba6 # v4.1.2

      - name: Download and verify mcp-publisher
        run: |
          set -euo pipefail
          os="$(uname -s | tr '[:upper:]' '[:lower:]')"
          arch="$(uname -m | sed 's/x86_64/amd64/;s/aarch64/arm64/')"
          archive="mcp-publisher_${os}_${arch}.tar.gz"
          base_url="https://github.com/modelcontextprotocol/registry/releases/download/${MCP_PUBLISHER_VERSION}"

          curl --fail --location --silent --show-error --output "$archive" "$base_url/$archive"
          curl --fail --location --silent --show-error --output "$archive.sigstore.json" "$base_url/$archive.sigstore.json"
          cosign verify-blob \
            --bundle "$archive.sigstore.json" \
            --certificate-identity "https://github.com/modelcontextprotocol/registry/.github/workflows/release.yml@refs/tags/${MCP_PUBLISHER_VERSION}" \
            --certificate-oidc-issuer "https://token.actions.githubusercontent.com" \
            "$archive"
          tar xzf "$archive" mcp-publisher
          rm -f "$archive" "$archive.sigstore.json"

      - name: Authenticate to MCP Registry
        run: ./mcp-publisher login github --token ${{ secrets.MCP_GITHUB_TOKEN }}

      # Optional:
      # - name: Set version in server.json
      #   run: |
      #     VERSION=${GITHUB_REF#refs/tags/v}
      #     jq --arg v "$VERSION" '.version = $v' server.json > server.tmp && mv server.tmp server.json

      - name: Publish server to MCP Registry
        run: ./mcp-publisher publish
```

```yaml DNS authentication theme={null}
name: Publish to MCP Registry

on:
  push:
    tags: ["v*"] # Triggers on version tags like v1.0.0

jobs:
  publish:
    runs-on: ubuntu-latest
    permissions:
      contents: read
    env:
      MCP_PUBLISHER_VERSION: v1.8.1

    steps:
      - name: Checkout code
        uses: actions/checkout@v5

      ### Publish underlying npm package:

      - name: Set up Node.js
        uses: actions/setup-node@v5
        with:
          node-version: "lts/*"

      - name: Install dependencies
        run: npm ci

      - name: Run tests
        run: npm run test --if-present

      - name: Build package
        run: npm run build --if-present

      - name: Publish package to npm
        run: npm publish
        env:
          NODE_AUTH_TOKEN: ${{ secrets.NPM_TOKEN }}

      ### Publish MCP server:

      - name: Install cosign
        uses: sigstore/cosign-installer@6f9f17788090df1f26f669e9d70d6ae9567deba6 # v4.1.2

      - name: Download and verify mcp-publisher
        run: |
          set -euo pipefail
          os="$(uname -s | tr '[:upper:]' '[:lower:]')"
          arch="$(uname -m | sed 's/x86_64/amd64/;s/aarch64/arm64/')"
          archive="mcp-publisher_${os}_${arch}.tar.gz"
          base_url="https://github.com/modelcontextprotocol/registry/releases/download/${MCP_PUBLISHER_VERSION}"

          curl --fail --location --silent --show-error --output "$archive" "$base_url/$archive"
          curl --fail --location --silent --show-error --output "$archive.sigstore.json" "$base_url/$archive.sigstore.json"
          cosign verify-blob \
            --bundle "$archive.sigstore.json" \
            --certificate-identity "https://github.com/modelcontextprotocol/registry/.github/workflows/release.yml@refs/tags/${MCP_PUBLISHER_VERSION}" \
            --certificate-oidc-issuer "https://token.actions.githubusercontent.com" \
            "$archive"
          tar xzf "$archive" mcp-publisher
          rm -f "$archive" "$archive.sigstore.json"

      # !!!!!!!!!!!!!!!!!!!!!!!!!!!!!!!!!!!!!!!!!!!!!!!!!!!!!!!!!!!!!!!!
      # TODO: Replace `example.com` with your domain name
      # !!!!!!!!!!!!!!!!!!!!!!!!!!!!!!!!!!!!!!!!!!!!!!!!!!!!!!!!!!!!!!!!
      - name: Authenticate to MCP Registry
        run: ./mcp-publisher login dns --domain example.com --private-key ${{ secrets.MCP_PRIVATE_KEY }}

      # Optional:
      # - name: Set version in server.json
      #   run: |
      #     VERSION=${GITHUB_REF#refs/tags/v}
      #     jq --arg v "$VERSION" '.version = $v' server.json > server.tmp && mv server.tmp server.json

      - name: Publish server to MCP Registry
        run: ./mcp-publisher publish
```

## Step 2: Add Secrets

You may need to add a secret depending on which authentication method you choose:

* **GitHub OIDC Authentication**: No dedicated secret necessary.
* **GitHub PAT Authentication**: Add a `MCP_GITHUB_TOKEN` secret with a GitHub Personal Access Token. The registry only needs to read your organization role to confirm you are an **Owner** before granting its namespace, so grant the minimum for that and **no** repository scopes (the registry never reads or writes your code):

  * **Classic PAT**: the `read:org` scope (`read:user` is *not* needed; a bare token still authenticates and publishes to your personal namespace).
  * **Fine-grained PAT**: the **Organization permissions → Members → Read-only** permission (the equivalent of `read:org`). Without it you'll get your personal namespace only. A fine-grained PAT is scoped to one resource owner, so create it for the organization you're publishing to.

  For an **organization** token, store it as an **Environment secret** on the `mcp-registry-publish` environment rather than a plain repository secret — see "Securing your registry token in CI" below for why this matters and how to configure the environment.
* **DNS Authentication**: Add a `MCP_PRIVATE_KEY` secret with your Ed25519 private key.

You may also need to add secrets for your package registry. For example, the workflow above needs an `NPM_TOKEN` secret with your npm token.

For information about how to add secrets to a repository, see [Using secrets in GitHub Actions](https://docs.github.com/en/actions/how-tos/write-workflows/choose-what-workflows-do/use-secrets).

### Securing your registry token in CI

Whichever token you use to authenticate, treat it as a high-value credential. When you authenticate to an **organization** namespace, the resulting registry token can publish — and overwrite — **any** server under `io.github.<org>/*`, not just the one in this repository. The relevant question for your threat model is therefore: *who can cause code to run in a job where this secret is exposed?* By default that is **every repository writer** (via branch or tag pushes), not only org Owners — so a plain repo secret quietly widens publish access to everyone with write access.

GitHub gives you the tools to close that gap. We recommend, in increasing order of strength:

1. **Store the token as an [Environment secret](https://docs.github.com/en/actions/how-tos/deploy/configure-and-manage-deployments/manage-environments), not a repository or organization secret.** A job can only read an environment secret when it declares `environment:` (as the PAT example above does). Note that the `environment:` key alone protects nothing: if the environment does not exist yet, GitHub **auto-creates it with no protection rules** on first run, and a job that declares `environment:` still also receives ordinary repository and organization secrets. The protection comes from storing the token *as a secret on that environment* and configuring the environment (steps 2–3 below) — not from the `environment:` key by itself.
2. **Restrict that environment to your default branch and/or release tags** with a [deployment branch rule](https://docs.github.com/en/actions/how-tos/deploy/configure-and-manage-deployments/manage-environments#deployment-branches-and-tags), and protect that branch with [required pull request reviews](https://docs.github.com/en/repositories/configuring-branches-and-merges-in-your-repository/managing-protected-branches/about-protected-branches). Now only reviewed, maintainer-approved code can ever reach the token.
3. **(Strongest) Add a [required reviewer](https://docs.github.com/en/actions/how-tos/deploy/configure-and-manage-deployments/manage-environments#required-reviewers) to the environment** so each publish pauses for an explicit human approval.

Two pitfalls to avoid regardless of the above:

* **Never publish from a `pull_request_target` workflow that checks out PR-head code.** That trigger runs with your secrets in the base-repo context, so an untrusted fork PR could exfiltrate the token. Environment branch rules do **not** protect you here (the ref is still your base branch) — only required reviewers do.
* **Avoid self-hosted runners for the publish job on public repositories**, where fork PRs may be able to schedule jobs onto them.

By default, pull requests **from forks** receive no secrets and cannot push branches, so external contributors cannot reach the token without one of the misconfigurations above.

## Step 3: Tag and Release

Create and push a version tag to trigger the workflow:

```bash theme={null}
git tag v1.0.0
git push origin v1.0.0
```

The workflow will run tests, build the package, publish the package to npm, and publish the server to the MCP Registry.

## Troubleshooting

| Error Message | Action |
| - | - |
| "Authentication failed" | Ensure `id-token: write` permission is set for OIDC, or check secrets. |
| "invalid audience" | Your `mcp-publisher` binary is too old for this registry deployment. Update `MCP_PUBLISHER_VERSION` to a compatible release and rerun the workflow. |
| "Package validation failed" | Verify your package successfully published to the package registry (e.g., npm, PyPI), and that your package has the [necessary verification information](./package-types). |