# The MCP Registry Moderation Policy
Source: https://modelcontextprotocol.io/registry/moderation-policy

> [!NOTE]
>
> The MCP Registry is currently in preview. Breaking changes or data resets may occur before general availability. If you encounter any issues, please report them on [GitHub](https://github.com/modelcontextprotocol/registry/issues).

**TL;DR**: The MCP Registry is quite permissive! We only remove illegal content, malware, spam, and completely broken servers.

## Scope

This policy applies to the official MCP Registry at `registry.modelcontextprotocol.io`.

Subregistries may have their own moderation policies. If you have questions about content on a specific subregistry, please contact them directly.

## Disclaimer

The MCP Registry **does not** make guarantees about moderation, and consumers should assume minimal-to-no moderation.

The MCP Registry is a community supported project, and we have limited active moderation capabilities. We largely rely on upstream package registries (like NPM, PyPI, and Docker) or downstream subregistries (like the GitHub MCP Registry) to do more in-depth moderation.

This means there may be content in the MCP Registry that should be removed under this policy, but which we haven't yet removed. Consumers should treat scraped data accordingly.

## What We Remove

We will remove servers that contain:

* Illegal content, which includes obscene content, copyright violations, and hacking tools
* Malware, regardless of intentions
* Spam, especially mass-created servers that disrupt the registry. Examples:
  * The same server being submitted multiple times under different names
  * A server that doesn't do anything but provide a fixed response with some marketing copy
  * A server with a description stuffed with marketing copy and an unrelated implementation
* Non-functioning servers

## What We Don't Remove

Generally, we believe in keeping the registry open and pushing moderation to subregistries. We therefore **won't** remove:

* Low-quality or buggy servers
* Servers with security vulnerabilities
* Servers that do the same thing as other servers
* Servers that provide or contain adult content

## How Removal Works

When we remove a server, we set the server's `status` to `"deleted"`, but the server's metadata remains accessible via the MCP Registry API. Aggregators may then remove the server from their indexes.

In extreme cases, we may overwrite or erase the server's metadata. For example, if the metadata itself is unlawful.

## Appeals

Think we made a mistake? Open an issue on our [GitHub repository](https://github.com/modelcontextprotocol/registry) with:

* The name of the server
* Why you believe the server doesn't meet the above criteria for removal

## Changes to This Policy

We're still learning how best to run the MCP Registry! As such, we might end up changing this policy in the future.