# MCP Registry Supported Package Types
Source: https://modelcontextprotocol.io/registry/package-types

> [!NOTE]
>
> The MCP Registry is currently in preview. Breaking changes or data resets may occur before general availability. If you encounter any issues, please report them on [GitHub](https://github.com/modelcontextprotocol/registry/issues).

# Package Types

The MCP Registry supports several different package types, and each package type has its own verification method.

## npm Packages

For npm packages, the MCP Registry currently supports the npm public registry (`https://registry.npmjs.org`) only.

npm packages use `"registryType": "npm"` in `server.json`. For example:

```json server.json highlight={9} theme={null}
{
  "$schema": "https://static.modelcontextprotocol.io/schemas/2025-12-11/server.schema.json",
  "name": "io.github.username/email-integration-mcp",
  "title": "Email Integration",
  "description": "Send emails and manage email accounts",
  "version": "1.0.0",
  "packages": [
    {
      "registryType": "npm",
      "identifier": "@username/email-integration-mcp",
      "version": "1.0.0",
      "transport": {
        "type": "stdio"
      }
    }
  ]
}
```

### Ownership Verification

The MCP Registry verifies ownership of npm packages by checking `mcpName` in `package.json`. The `mcpName` property **MUST** match the server name from `server.json`. For example:

```json package.json theme={null}
{
  "name": "@username/email-integration-mcp",
  "version": "1.0.0",
  "mcpName": "io.github.username/email-integration-mcp"
}
```

## PyPI Packages

For PyPI packages, the MCP Registry currently supports the official PyPI registry (`https://pypi.org`) only.

PyPI packages use `"registryType": "pypi"` in `server.json`. For example:

```json server.json highlight={9} theme={null}
{
  "$schema": "https://static.modelcontextprotocol.io/schemas/2025-12-11/server.schema.json",
  "name": "io.github.username/database-query-mcp",
  "title": "Database Query",
  "description": "Execute SQL queries and manage database connections",
  "version": "1.0.0",
  "packages": [
    {
      "registryType": "pypi",
      "identifier": "database-query-mcp",
      "version": "1.0.0",
      "transport": {
        "type": "stdio"
      }
    }
  ]
}
```

### Ownership Verification

The MCP Registry verifies ownership of PyPI packages by checking for the existence of an `mcp-name: $SERVER_NAME` string in the package README (which becomes the package description on PyPI). The string may be hidden in a comment, but the `$SERVER_NAME` portion **MUST** match the server name from `server.json`. For example:

```markdown README.md highlight={5} theme={null}
# Database Query MCP Server

This MCP server executes SQL queries and manages database connections.

<!-- mcp-name: io.github.username/database-query-mcp -->
```

The `mcp-name:` token must be followed by a boundary — a newline, whitespace, an HTML tag, or the comment close `-->`. Keep it on its own line or inside `<!-- … -->`; do not glue it directly to trailing characters such as a sentence-ending period (`…/database-query-mcp.`), which prevents the match.

## NuGet Packages

For NuGet packages, the MCP Registry currently supports the official NuGet registry (`https://api.nuget.org/v3/index.json`) only.

NuGet packages use `"registryType": "nuget"` in `server.json`. For example:

```json server.json highlight={9} theme={null}
{
  "$schema": "https://static.modelcontextprotocol.io/schemas/2025-12-11/server.schema.json",
  "name": "io.github.username/azure-devops-mcp",
  "title": "Azure DevOps",
  "description": "Manage Azure DevOps work items and pipelines",
  "version": "1.0.0",
  "packages": [
    {
      "registryType": "nuget",
      "identifier": "Username.AzureDevOpsMcp",
      "version": "1.0.0",
      "transport": {
        "type": "stdio"
      }
    }
  ]
}
```

### Ownership Verification

The MCP Registry verifies ownership of NuGet packages by checking for the existence of an `mcp-name: $SERVER_NAME` string in the package README. The string may be hidden in a comment, but the `$SERVER_NAME` portion **MUST** match the server name from `server.json`. For example:

```markdown README.md highlight={5} theme={null}
# Azure DevOps MCP Server

This MCP server manages Azure DevOps work items and pipelines.

<!-- mcp-name: io.github.username/azure-devops-mcp -->
```

The `mcp-name:` token must be followed by a boundary — a newline, whitespace, an HTML tag, or the comment close `-->`. Keep it on its own line or inside `<!-- … -->`; do not glue it directly to trailing characters such as a sentence-ending period (`…/azure-devops-mcp.`), which prevents the match.

## Cargo (Rust) Packages

For Cargo packages, the MCP Registry currently supports the official crates.io registry (`https://crates.io`) only.

Cargo packages use `"registryType": "cargo"` in `server.json`. For example:

```json server.json highlight={9} theme={null}
{
  "$schema": "https://static.modelcontextprotocol.io/schemas/2025-12-11/server.schema.json",
  "name": "io.github.username/widget-mcp",
  "title": "Widget",
  "description": "Rust-native MCP server",
  "version": "0.3.0",
  "packages": [
    {
      "registryType": "cargo",
      "identifier": "widget-mcp",
      "version": "0.3.0",
      "transport": {
        "type": "stdio"
      }
    }
  ]
}
```

### Runtime Model

Cargo's runtime model differs from npm/PyPI/NuGet. `cargo install <crate>` places the compiled binary on PATH at `~/.cargo/bin`, after which MCP clients invoke it directly by name. There is no per-invocation runner equivalent to `npx` (npm), `uvx` (PyPI), or `dnx` (NuGet, .NET 10 SDK Preview 6+) — install is one-time, execution is by binary name. The Cargo example above intentionally omits `runtimeHint` for this reason.

Rust MCP authors have two first-class distribution paths:

* **Cargo (`registryType: cargo`)** — source-distributed via crates.io. End users need the Rust toolchain (`rustup`) to run `cargo install`. Idiomatic for the Rust ecosystem and consistent with how Rust CLIs are typically published.
* **MCPB (`registryType: mcpb`)** — prebuilt binary distributed via GitHub or GitLab Releases. End users need no toolchain. Right choice if the priority is "no Rust toolchain required."

Both paths are supported; the choice is the author's. Cargo native support exists so Rust authors who prefer source distribution are not forced into the MCPB binary-packaging workaround.

### Ownership Verification

The MCP Registry verifies ownership of Cargo packages by checking for the existence of an `mcp-name: $SERVER_NAME` string in the package README (which is rendered to HTML and served by crates.io's static CDN). The `$SERVER_NAME` portion **MUST** match the server name from `server.json`. For example:

```markdown README.md highlight={5} theme={null}
# Widget MCP Server

A Rust-native MCP server for widget operations.

- MCP Registry name: `mcp-name: io.github.username/widget-mcp`
```

**Cargo-specific gotcha:** Unlike PyPI and NuGet (which preserve HTML comments in their README rendering), **crates.io strips HTML comments during markdown→HTML conversion**. The `<!-- mcp-name: ... -->` hidden-comment form that works for PyPI/NuGet **does not work for cargo** — the token will not appear in the rendered HTML the validator inspects. Cargo authors must include the `mcp-name:` token as visible markdown text. A simple bullet in the Links section is the recommended pattern.

## Docker/OCI Images

For Docker/OCI images, the MCP Registry currently supports:

* Docker Hub (`docker.io`)
* GitHub Container Registry (`ghcr.io`)
* Quay.io (`quay.io`)
* Google Artifact Registry (any `*.pkg.dev` domain)
* Azure Container Registry (`*.azurecr.io`)
* Microsoft Container Registry (`mcr.microsoft.com`)

Docker/OCI images use `"registryType": "oci"` in `server.json`. For example:

```json server.json highlight={9} theme={null}
{
  "$schema": "https://static.modelcontextprotocol.io/schemas/2025-12-11/server.schema.json",
  "name": "io.github.username/kubernetes-manager-mcp",
  "title": "Kubernetes Manager",
  "description": "Deploy and manage Kubernetes resources",
  "version": "1.0.0",
  "packages": [
    {
      "registryType": "oci",
      "identifier": "docker.io/yourusername/kubernetes-manager-mcp:1.0.0",
      "transport": {
        "type": "stdio"
      }
    }
  ]
}
```

The format of `identifier` is `registry/namespace/repository:tag`. For example, `docker.io/user/app:1.0.0`, `ghcr.io/user/app:1.0.0`, or `quay.io/myorg/my-mcp-server:1.0.0`. The tag can also be specified as a digest.

### Ownership Verification

The MCP Registry verifies ownership of Docker/OCI images by checking for an `io.modelcontextprotocol.server.name` annotation. The value of the `io.modelcontextprotocol.server.name` annotation **MUST** match the server name from `server.json`. For example:

```dockerfile Dockerfile theme={null}
LABEL io.modelcontextprotocol.server.name="io.github.username/kubernetes-manager-mcp"
```

## MCPB Packages

For MCPB packages, the MCP Registry currently supports MCPB artifacts hosted via GitHub or GitLab releases.

MCPB packages use `"registryType": "mcpb"` in `server.json`. For example:

```json server.json highlight={9} theme={null}
{
  "$schema": "https://static.modelcontextprotocol.io/schemas/2025-12-11/server.schema.json",
  "name": "io.github.username/image-processor-mcp",
  "title": "Image Processor",
  "description": "Process and transform images with various filters",
  "version": "1.0.0",
  "packages": [
    {
      "registryType": "mcpb",
      "identifier": "https://github.com/username/image-processor-mcp/releases/download/v1.0.0/image-processor.mcpb",
      "fileSha256": "fe333e598595000ae021bd27117db32ec69af6987f507ba7a63c90638ff633ce",
      "transport": {
        "type": "stdio"
      }
    }
  ]
}
```

### Verification

The MCPB package URL (`identifier` in `server.json`) **MUST** contain the string "mcp". That can be as part of the `.mcpb` file extension or in the name of the repository.

The package metadata in `server.json` **MUST** include a `fileSha256` property with a SHA-256 hash of the MCPB artifact, which can be computed using the `openssl` command:

```bash theme={null}
openssl dgst -sha256 image-processor.mcpb
```

The MCP Registry does not validate this hash; however, MCP clients **do** validate the hash before installation to ensure file integrity. Downstream registries may also implement their own validation.