# Quickstart: Publish an MCP Server to the MCP Registry
Source: https://modelcontextprotocol.io/registry/quickstart

> [!NOTE]
>
> The MCP Registry is currently in preview. Breaking changes or data resets may occur before general availability. If you encounter any issues, please report them on [GitHub](https://github.com/modelcontextprotocol/registry/issues).

This tutorial will show you how to publish an MCP server written in TypeScript to the MCP Registry using the official `mcp-publisher` CLI tool.

> [!NOTE]
>
> If you are publishing a non-npm package (PyPI, NuGet, OCI, MCPB), the overall flow is identical, but the ownership-verification step in [Step 1](#step-1-add-verification-information-to-the-package) is different per package type. See [Package Types](./package-types) for the verification mechanism that applies to your package, then return here and follow the remaining steps.

## Remote-only servers

If your MCP server is available only at a public remote endpoint, you can publish its metadata without a package. Skip the Node.js and npm prerequisites and Steps 1–2, then continue with [Step 3](#step-3-install-mcp-publisher). Your `server.json` must include a `remotes` entry and can omit `packages`:

```json server.json theme={null}
{
  "$schema": "https://static.modelcontextprotocol.io/schemas/2025-12-11/server.schema.json",
  "name": "io.github.my-username/weather",
  "title": "Weather",
  "description": "A remote MCP server for weather information.",
  "repository": {
    "url": "https://github.com/my-username/mcp-weather-server",
    "source": "github"
  },
  "version": "1.0.0",
  "remotes": [
    {
      "type": "streamable-http",
      "url": "https://weather.example.com/mcp"
    }
  ]
}
```

The remote URL must be publicly accessible. See [Publishing Remote Servers](./remote-servers) for transport, URL variable, and header options.

With any authentication method, the Registry verifies that you control the namespace in `name`; it does not verify that you control the remote URL. See [Ownership Verification](./remote-servers#ownership-verification) for details.

## Prerequisites

* **Node.js** — This tutorial assumes the MCP server is written in TypeScript.
* **npm account (package-based servers only)** — The MCP Registry only hosts metadata, not artifacts. Before publishing a package-based MCP server to the MCP Registry, we will publish the package to npm, so you will need an [npm](https://www.npmjs.com) account.
* **GitHub account** — The MCP Registry supports [multiple authentication methods](./authentication). For simplicity, this tutorial will use GitHub-based authentication, so you will need a [GitHub](https://github.com/) account.

If you do not have an MCP server written in TypeScript, you can copy the `weather-server-typescript` server from the [`modelcontextprotocol/quickstart-resources` repository](https://github.com/modelcontextprotocol/quickstart-resources) to follow along with this tutorial:

```bash theme={null}
git clone --depth 1 https://github.com/modelcontextprotocol/quickstart-resources.git
cp -r quickstart-resources/weather-server-typescript .
rm -rf quickstart-resources
cd weather-server-typescript
```

And edit `package.json` to reflect your information:

```diff package.json theme={null}
 {
-  "name": "mcp-quickstart-ts",
-  "version": "1.0.0",
+  "name": "@my-username/mcp-weather-server",
+  "version": "1.0.1",
   "main": "index.js",
```

```diff package.json theme={null}
   "license": "ISC",
-  "description": "",
+  "repository": {
+    "type": "git",
+    "url": "https://github.com/my-username/mcp-weather-server.git"
+  },
+  "description": "An MCP server for weather information.",
   "devDependencies": {
```

## Step 1: Add verification information to the package

The MCP Registry verifies that a server's underlying package matches its metadata. For npm packages, this requires adding an `mcpName` property to `package.json`:

```diff package.json theme={null}
 {
   "name": "@my-username/mcp-weather-server",
   "version": "1.0.1",
+  "mcpName": "io.github.my-username/weather",
   "main": "index.js",
```

The value of `mcpName` will be your server's name in the MCP Registry.

Because we will be using GitHub-based authentication, `mcpName` **must** start with `io.github.my-username/`.

## Step 2: Publish the package

The MCP Registry only hosts metadata, not artifacts, so we must publish the package to npm before publishing the server to the MCP Registry.

Ensure the distribution files are built:

```bash theme={null}
# Install dependencies
npm install

# Build the distribution files
npm run build
```

Then follow npm's [publishing guide](https://docs.npmjs.com/creating-and-publishing-scoped-public-packages). In particular, you will probably need to run the following commands:

```bash theme={null}
# If necessary, authenticate to npm
npm adduser

# Publish the package
npm publish --access public
```

You can verify your package is published by visiting its npm URL, such as [https://www.npmjs.com/package/@my-username/mcp-weather-server](https://www.npmjs.com/package/@my-username/mcp-weather-server).

## Step 3: Install `mcp-publisher`

Install the `mcp-publisher` CLI tool using a pre-built binary or [Homebrew](https://brew.sh):

```bash macOS/Linux theme={null}
curl -L "https://github.com/modelcontextprotocol/registry/releases/latest/download/mcp-publisher_$(uname -s | tr '[:upper:]' '[:lower:]')_$(uname -m | sed 's/x86_64/amd64/;s/aarch64/arm64/').tar.gz" | tar xz mcp-publisher && sudo mv mcp-publisher /usr/local/bin/
```

```powershell Windows theme={null}
$arch = if ([System.Runtime.InteropServices.RuntimeInformation]::ProcessArchitecture -eq "Arm64") { "arm64" } else { "amd64" }; Invoke-WebRequest -Uri "https://github.com/modelcontextprotocol/registry/releases/latest/download/mcp-publisher_windows_$arch.tar.gz" -OutFile "mcp-publisher.tar.gz"; tar xf mcp-publisher.tar.gz mcp-publisher.exe; rm mcp-publisher.tar.gz
# Move mcp-publisher.exe to a directory in your PATH
```

```bash Homebrew theme={null}
brew install mcp-publisher
```

Verify that `mcp-publisher` is correctly installed by running:

```bash theme={null}
mcp-publisher --help
```

You should see output like:

```text Output theme={null}
MCP Registry Publisher Tool

Usage:
  mcp-publisher <command> [arguments]

Commands:
  init          Create a server.json file template
  login         Authenticate with the registry
  logout        Clear saved authentication
  publish       Publish server.json to the registry
  status        Update the status of a server version
  validate      Validate server.json without publishing

Use 'mcp-publisher <command> --help' for more information about a command.
```

## Step 4: Create `server.json`

The `mcp-publisher init` command can generate a `server.json` template file with some information derived from your project.

The Registry limits the `description` field to 100 characters. Keep the description focused on what the server does; longer descriptions fail validation.

In your server project directory, run `mcp-publisher init`:

```bash theme={null}
mcp-publisher init
```

Open the generated `server.json` file, and you should see contents like:

```json server.json theme={null}
{
  "$schema": "https://static.modelcontextprotocol.io/schemas/2025-12-11/server.schema.json",
  "name": "io.github.my-username/weather",
  "description": "An MCP server for weather information.",
  "repository": {
    "url": "https://github.com/my-username/mcp-weather-server",
    "source": "github"
  },
  "version": "1.0.1",
  "packages": [
    {
      "registryType": "npm",
      "identifier": "@my-username/mcp-weather-server",
      "version": "1.0.1",
      "transport": {
        "type": "stdio"
      },
      "environmentVariables": [
        {
          "description": "Your API key for the service",
          "isRequired": true,
          "format": "string",
          "isSecret": true,
          "name": "YOUR_API_KEY"
        }
      ]
    }
  ]
}
```

Edit the contents as necessary:

```diff server.json theme={null}
 {
   "$schema": "https://static.modelcontextprotocol.io/schemas/2025-12-11/server.schema.json",
   "name": "io.github.my-username/weather",
   "description": "An MCP server for weather information.",
   "repository": {
     "url": "https://github.com/my-username/mcp-weather-server",
     "source": "github"
   },
   "version": "1.0.1",
   "packages": [
     {
       "registryType": "npm",
       "identifier": "@my-username/mcp-weather-server",
       "version": "1.0.1",
       "transport": {
         "type": "stdio"
-      },
-      "environmentVariables": [
-        {
-          "description": "Your API key for the service",
-          "isRequired": true,
-          "format": "string",
-          "isSecret": true,
-          "name": "YOUR_API_KEY"
-        }
-      ]
+      }
     }
   ]
 }
```

The `name` property in `server.json` **must** match the `mcpName` property in `package.json`.

> [!NOTE]
>
> For a [remote-only server](#remote-only-servers), `mcp-publisher init` still generates a `packages` entry. Replace the `packages` array with a `remotes` array, as shown in the remote-only example above.

## Step 5: Authenticate with the MCP Registry

For this tutorial, we will authenticate with the MCP Registry using GitHub-based authentication.

Run the `mcp-publisher login` command to initiate authentication:

```bash theme={null}
mcp-publisher login github
```

You should see output like:

```text Output theme={null}
Logging in with github...

To authenticate, please:
1. Go to: https://github.com/login/device
2. Enter code: ABCD-1234
3. Authorize this application
Waiting for authorization...
```

Visit the link, follow the prompts, and enter the authorization code that was printed in the terminal (e.g., `ABCD-1234` in the above output). Once complete, go back to the terminal, and you should see output like:

```text Output theme={null}
Successfully authenticated!
✓ Successfully logged in
```

## Step 6: Publish to the MCP Registry

Finally, publish your server to the MCP Registry using the `mcp-publisher publish` command:

```bash theme={null}
mcp-publisher publish
```

You should see output like:

```text Output theme={null}
Publishing to https://registry.modelcontextprotocol.io...
✓ Successfully published
✓ Server io.github.my-username/weather version 1.0.1
```

You can verify that your server is published by searching for it using the MCP Registry API:

```bash theme={null}
curl "https://registry.modelcontextprotocol.io/v0.1/servers?search=io.github.my-username/weather"
```

You should see your server's metadata in the search results JSON:

```text Output theme={null}
{"servers":[{ ... "name":"io.github.my-username/weather" ... }]}
```

## Troubleshooting

| Error Message | Action |
| - | - |
| "Registry validation failed for package" | Ensure your package includes the required ownership-verification marker for its package type. For npm this is `mcpName` in `package.json`; for PyPI and NuGet it is an `mcp-name: <server-name>` line (or HTML comment) in the package README; for other types see [Package Types](./package-types). |
| "Invalid or expired Registry JWT token" | Re-authenticate by running `mcp-publisher login github`. |
| "You do not have permission to publish this server" | Your authentication method doesn't match your server's namespace format. With GitHub auth, your server name must start with `io.github.your-username/`. |

## Next Steps

* Learn about [support for other package types](./package-types).
* Learn about [support for remote servers](./remote-servers).
* Learn how to [use other authentication methods](./authentication), such as [DNS authentication](./authentication#dns-authentication) which enables custom domains for server name prefixes.
* Learn how to [automate publishing with GitHub Actions](./github-actions).