# MCP Registry Aggregators
Source: https://modelcontextprotocol.io/registry/registry-aggregators

> [!NOTE]
>
> The MCP Registry is currently in preview. Breaking changes or data resets may occur before general availability. If you encounter any issues, please report them on [GitHub](https://github.com/modelcontextprotocol/registry/issues).

Aggregators are downstream consumers of the MCP Registry that provide additional value. For example, a server marketplace that provides user ratings and security scanning.

The MCP Registry provides an unauthenticated read-only REST API that aggregators can use to populate their data stores. Aggregators are expected to scrape data on a regular but infrequent basis (e.g., once per hour), and persist the data in their own data store. The MCP Registry **does not provide uptime or data durability guarantees**.

## Consuming the MCP Registry REST API

The base URL for the MCP Registry REST API is `https://registry.modelcontextprotocol.io`. It supports the following endpoints:

* [`GET /v0.1/servers`](https://registry.modelcontextprotocol.io/docs#/operations/list-servers-v0.1) — List all servers.
* [`GET /v0.1/servers/{serverName}/versions`](https://registry.modelcontextprotocol.io/docs#/operations/get-server-versions-v0.1) — List all versions of a server.
* [`GET /v0.1/servers/{serverName}/versions/{version}`](https://registry.modelcontextprotocol.io/docs#/operations/get-server-version-v0.1) — Get a specific version of a server. Use the special version `latest` to get the latest version of the server.

> [!WARNING]
>
> URL path parameters such as `serverName` and `version` **must** be URL-encoded. For example, `io.modelcontextprotocol/everything` must be encoded as `io.modelcontextprotocol%2Feverything`.

Aggregators will most likely scrape the `GET /v0.1/servers` endpoint.

### Pagination

The `GET /v0.1/servers` endpoint supports cursor-based pagination.

For example, the first page can be fetched using a `limit` query parameter:

```bash theme={null}
curl "https://registry.modelcontextprotocol.io/v0.1/servers?limit=100"
```

```jsonc Output highlight={5} theme={null}
{
  "servers": [
    /* ... */
  ],
  "metadata": {
    "count": 100,
    "nextCursor": "com.example/my-server:1.0.0",
  },
}
```

Then subsequent pages can be fetched by passing the `nextCursor` value as the `cursor` query parameter:

```bash theme={null}
curl "https://registry.modelcontextprotocol.io/v0.1/servers?limit=100&cursor=com.example/my-server:1.0.0"
```

### Filtering Since

The `GET /v0.1/servers` endpoint supports filtering servers that have been updated since a given timestamp.

For example, servers that have been updated since 2025-10-23 can be fetched using an `updated_since` query parameter in [RFC 3339](https://datatracker.ietf.org/doc/html/rfc3339) date-time format:

```bash theme={null}
curl "https://registry.modelcontextprotocol.io/v0.1/servers?updated_since=2025-10-23T00:00:00.000Z"
```

### Efficient synchronization

After the initial paginated download, use `updated_since` for subsequent syncs instead of downloading the entire registry again. Keep the same timestamp while following every `nextCursor`, and save a new checkpoint only after all pages have been applied successfully. Keep a small overlap between sync windows and deduplicate by server name and version so retries and timestamp boundaries do not lose updates. Incremental results include deleted servers; apply those status changes to your local copy too.

Use a client that negotiates and decodes HTTP compression, for example `curl --compressed`. Persist results locally and avoid repeating a full crawl for each user request. If a request fails or is rate limited, retry with backoff rather than restarting concurrent full downloads.

## Server Status

Server metadata is generally immutable, except for the `status` field which may be updated to, e.g., `"deprecated"` or `"deleted"`. We recommend that aggregators keep their copy of each server's `status` up to date.

The `"deleted"` status typically indicates that a server has violated our permissive [moderation policy](./moderation-policy), suggesting the server might be spam, malware, or illegal. Aggregators may prefer to remove these servers from their index.

## Acting as a Subregistry

A subregistry is an aggregator that also implements the [OpenAPI spec](https://github.com/modelcontextprotocol/registry/blob/main/docs/reference/api/openapi.yaml) defined by the MCP Registry. This allows clients, such as MCP host applications, to consume server metadata via a standardized interface.

The subregistry OpenAPI spec allows subregistries to inject custom metadata via the `_meta` field. For example, a subregistry could inject user ratings, download counts, and security scan results:

```json server.json highlight={17-26} theme={null}
{
  "$schema": "https://static.modelcontextprotocol.io/schemas/2025-12-11/server.schema.json",
  "name": "io.github.username/email-integration-mcp",
  "title": "Email Integration",
  "description": "Send emails and manage email accounts",
  "version": "1.0.0",
  "packages": [
    {
      "registryType": "npm",
      "identifier": "@username/email-integration-mcp",
      "version": "1.0.0",
      "transport": {
        "type": "stdio"
      }
    }
  ],
  "_meta": {
    "com.example.subregistry/custom": {
      "user_rating": 4.5,
      "download_count": 12345,
      "security_scan": {
        "last_scanned": "2025-10-23T12:00:00Z",
        "vulnerabilities_found": 0
      }
    }
  }
}
```

We recommend that custom metadata be put under a key that reflects the subregistry (e.g., `"com.example.subregistry/custom"` in the above example).