# Publishing Remote Servers
Source: https://modelcontextprotocol.io/registry/remote-servers

> [!NOTE]
>
> The MCP Registry is currently in preview. Breaking changes or data resets may occur before general availability. If you encounter any issues, please report them on [GitHub](https://github.com/modelcontextprotocol/registry/issues).

The MCP Registry supports remote MCP servers via the `remotes` property in `server.json`:

```json server.json highlight={7-12} theme={null}
{
  "$schema": "https://static.modelcontextprotocol.io/schemas/2025-12-11/server.schema.json",
  "name": "com.example/acme-analytics",
  "title": "ACME Analytics",
  "description": "Real-time business intelligence and reporting platform",
  "version": "2.0.0",
  "remotes": [
    {
      "type": "streamable-http",
      "url": "https://analytics.example.com/mcp"
    }
  ]
}
```

A remote server **MUST** be publicly accessible at its specified URL.

A server with only `remotes` does not need a `packages` entry, so the package ownership verification described in [Package Types](./package-types) does not apply.

## Ownership Verification

When you publish, the Registry verifies that you control the namespace in the server `name` using your [authentication method](./authentication). It does **not** verify that you control the remote URL, regardless of authentication method:

* With [GitHub authentication](./authentication#github-authentication), a server named `io.github.my-username/weather` proves control of the `my-username` GitHub account, not of the domain serving the remote URL.
* With [DNS authentication](./authentication#dns-authentication) or [HTTP authentication](./authentication#http-authentication), a server named `com.example/weather` proves control of `example.com`, but the Registry does not check that the remote URL is on `example.com`.

If your remote URL is on a domain you control, consider using DNS or HTTP authentication so the server name reflects that domain. This lets users see that the server name and remote URL belong to the same publisher.

Multiple server names can reference the same remote URL. An existing listing does not reserve that URL or prevent another publisher from listing it under a namespace they control. Sharing a URL does not grant permission to publish, edit, or change the status of another publisher's listing.

Consumers should identify registry records by server name and version, not by remote URL. A URL lookup may match multiple server names, each with its own metadata, headers, and template variables. Do not merge configurations or infer publisher ownership or endorsement from a shared URL.

## Transport Type

Remote servers should use the Streamable HTTP transport. The SSE transport is [deprecated](/specification/draft/deprecated), so publish an `"sse"` remote only to support existing clients. Remote servers can also support both transports simultaneously at different URLs.

Specify the transport by setting the `type` property of the `remotes` entry to either `"streamable-http"` or `"sse"`:

```json server.json highlight={9,13} theme={null}
{
  "$schema": "https://static.modelcontextprotocol.io/schemas/2025-12-11/server.schema.json",
  "name": "com.example/acme-analytics",
  "title": "ACME Analytics",
  "description": "Real-time business intelligence and reporting platform",
  "version": "2.0.0",
  "remotes": [
    {
      "type": "streamable-http",
      "url": "https://analytics.example.com/mcp"
    },
    {
      "type": "sse",
      "url": "https://analytics.example.com/sse"
    }
  ]
}
```

## URL Template Variables

Remote servers can define URL template variables using `{curly_braces}` notation. This enables multi-tenant deployments where a single server definition can support multiple endpoints with configurable values:

```json server.json highlight={10-17} theme={null}
{
  "$schema": "https://static.modelcontextprotocol.io/schemas/2025-12-11/server.schema.json",
  "name": "com.example/acme-analytics",
  "title": "ACME Analytics",
  "description": "Real-time business intelligence and reporting platform",
  "version": "2.0.0",
  "remotes": [
    {
      "type": "streamable-http",
      "url": "https://{tenant_id}.analytics.example.com/mcp",
      "variables": {
        "tenant_id": {
          "description": "Your tenant identifier (e.g., 'us-cell1', 'emea-cell1')",
          "isRequired": true
        }
      }
    }
  ]
}
```

When configuring this server, users provide their `tenant_id` value, and the URL template gets resolved to the appropriate endpoint (e.g., `https://us-cell1.analytics.example.com/mcp`).

Variables support additional properties like `default`, `choices`, and `isSecret`:

```json server.json highlight={12-22} theme={null}
{
  "$schema": "https://static.modelcontextprotocol.io/schemas/2025-12-11/server.schema.json",
  "name": "com.example/multi-region-mcp",
  "title": "Multi-Region MCP",
  "description": "MCP server with regional endpoints",
  "version": "1.0.0",
  "remotes": [
    {
      "type": "streamable-http",
      "url": "https://api.example.com/{region}/mcp",
      "variables": {
        "region": {
          "description": "Deployment region",
          "isRequired": true,
          "choices": [
            "us-east-1",
            "eu-west-1",
            "ap-southeast-1"
          ],
          "default": "us-east-1"
        }
      }
    }
  ]
}
```

## HTTP Headers

MCP clients can be instructed to send specific HTTP headers by adding the `headers` property to the `remotes` entry:

```json server.json highlight={11-18} theme={null}
{
  "$schema": "https://static.modelcontextprotocol.io/schemas/2025-12-11/server.schema.json",
  "name": "com.example/acme-analytics",
  "title": "ACME Analytics",
  "description": "Real-time business intelligence and reporting platform",
  "version": "2.0.0",
  "remotes": [
    {
      "type": "streamable-http",
      "url": "https://analytics.example.com/mcp",
      "headers": [
        {
          "name": "X-API-Key",
          "description": "API key for authentication",
          "isRequired": true,
          "isSecret": true
        }
      ]
    }
  ]
}
```

## Supporting Remote and Non-remote Installation

The `remotes` property can coexist with the `packages` property in `server.json` in order to allow MCP host applications to choose the preferred method of installation.

```json server.json highlight={7-22} theme={null}
{
  "$schema": "https://static.modelcontextprotocol.io/schemas/2025-12-11/server.schema.json",
  "name": "io.github.username/email-integration-mcp",
  "title": "Email Integration",
  "description": "Send emails and manage email accounts",
  "version": "1.0.0",
  "remotes": [
    {
      "type": "streamable-http",
      "url": "https://email.example.com/mcp"
    }
  ],
  "packages": [
    {
      "registryType": "npm",
      "identifier": "@example/email-integration-mcp",
      "version": "1.0.0",
      "transport": {
        "type": "stdio"
      }
    }
  ]
}
```