# Official MCP Registry Terms of Service
Source: https://modelcontextprotocol.io/registry/terms-of-service

> [!NOTE]
>
> The MCP Registry is currently in preview. Breaking changes or data resets may occur before general availability. If you encounter any issues, please report them on [GitHub](https://github.com/modelcontextprotocol/registry/issues).

**Effective date: 2025-09-02**

## Overview

These terms (“Terms”) govern your access to and use of the official MCP Registry (the service hosted at [https://registry.modelcontextprotocol.io/](https://registry.modelcontextprotocol.io/) or a successor location) (“Registry”), including submissions or publications of MCP servers, references to MCP servers or to data about such servers and/or their developers (“Registry Data”), and related conduct. The Registry is intended to be a centralized repository of MCP servers developed by community members to facilitate easy access by AI applications.

These terms are governed by the laws of the State of California.

## For All Users

1. No Warranties. The Registry is provided “as is” with no warranties of any kind. That means we don't guarantee the accuracy, completeness, safety, durability, or availability of the Registry, servers included in the registry, or Registry Data. In short, we’re also not responsible for any MCP servers or Registry Data, and we highly recommend that you evaluate each MCP server and its suitability for your intended use case(s) before deciding whether to use it.

2. Access and Use Requirements. To access or use the Registry, you must:
   1. Be at least 18 years old.
   2. Use the Registry, MCP servers in the Registry, and Registry Data only in ways that are legal under the applicable laws of the United States or other countries including the country in which you are a resident or from which you access and use the Registry, and not be barred from accessing or using the Registry under such laws. You will comply with all applicable law, regulation, and third party rights (including, without limitation, laws regarding the import or export of data or software, privacy, intellectual property, and local laws). You will not use the Registry, MCP servers, or Registry Data to encourage or promote illegal activity or the violation of third party rights or terms of service.
   3. Log in via method(s) approved by the Registry maintainers, which may involve using applications or other software owned by third parties.

3. Entity Use. If you are accessing or using the Registry on behalf of an entity, you represent and warrant that you have authority to bind that entity to these Terms. By accepting these Terms, you are doing so on behalf of that entity (and all references to “you” in these Terms refer to that entity).

4. Account Information. In order to access or use the Registry, you may be required to provide certain information (such as identification or contact details) as part of a registration process or in connection with your access or use of the Registry or MCP servers therein. Any information you give must be accurate and up-to-date, and you agree to inform us promptly of any updates. You understand that your use of the Registry may be monitored to ensure quality and verify your compliance with these Terms.

5. Feedback. You are under no obligation to provide feedback or suggestions. If you provide feedback or suggestions about the Registry or the Model Context Protocol, then we (and those we allow) may use such information without obligation to you.

6. Branding. Only use the term “Official MCP Registry” where it is clear it refers to the Registry, and does not imply affiliation, endorsement, or sponsorship. For example, you can permissibly say “Acme Inc. keeps its data up to date by automatically pulling data from the Official MCP Registry” or “This data comes from the Official MCP Registry,” but cannot say “This is the website for the Official MCP Registry,” “We’re the premier destination to view Official MCP Registry data,” or “We’ve partnered with the Official MCP Registry to provide this data.”

7. Modification. We may modify the Terms or any portion to, for example, reflect changes to the law or changes to the Model Context Protocol. We’ll post notice of modifications to the Terms to this website or a successor location. If you do not agree to the modified Terms, you should discontinue your access to and/or use of the Registry. Your continued access to and/or use of the Registry constitutes your acceptance of any modified Terms.

8. Additional Terms. Depending on your intended use case(s), you must also abide by applicable terms below.

## For MCP Developers

9. Prohibitions. By accessing and using the Registry, including by submitting MCP servers and/or Registry Data, you agree not to:
   1. Share malicious or harmful content, such as malware, even in good faith or for research purposes, or perform any action with the intent of introducing any viruses, worms, defects, Trojan horses, malware, or any items of a destructive nature;
   2. Defame, abuse, harass, stalk, or threaten others;
   3. Interfere with or disrupt the Registry or any associated servers or networks;
   4. Submit data with the intent of confusing or misleading others, including but not limited to via spam, posting off-topic marketing content, posting MCP servers in a way that falsely implies affiliation with or endorsement by a third party, or repeatedly posting the same or similar MCP servers under different names;
   5. Promote or facilitate unlawful online gambling or disruptive commercial messages or advertisements;
   6. Use the Registry for any activities where the use or failure of the Registry could lead to death, personal injury, or environmental damage;
   7. Use the Registry to process or store any data that is subject to the International Traffic in Arms Regulations maintained by the U.S. Department of State.

10. License. You agree that metadata about MCP servers you submit (e.g., schema name and description, URLs, identifiers) and other Registry Data is intended to be public, and will be dedicated to the public domain under [CC0 1.0 Universal](https://creativecommons.org/publicdomain/zero/1.0/). By submitting such data, you agree that you have the legal right to make this dedication (i.e., you own the copyright to these submissions or have permission from the copyright owner(s) to do so) and intend to do so. You understand that this dedication is perpetual, irrevocable, and worldwide, and you waive any moral rights you may have in your contributions to the fullest extent permitted by law. This dedication applies only to Registry Data and not to packages in third party registries that you might point to.

11. Privacy and Publicity. You understand that any MCP server metadata you publish may be made public. This includes personal data such as your GitHub username, domain name, or details from your server description. Moreover, you understand that others may process personal information included in your MCP server metadata. For example, subregistries might enrich this data by adding how many stars your GitHub repository has, or perform automated security scanning on your code. By publishing a server, you agree that others may engage in this sort of processing, and you waive rights you might have in some jurisdictions to access, rectify, erase, restrict, or object to such processing.