# Versioning Published MCP Servers
Source: https://modelcontextprotocol.io/registry/versioning

> [!NOTE]
>
> The MCP Registry is currently in preview. Breaking changes or data resets may occur before general availability. If you encounter any issues, please report them on [GitHub](https://github.com/modelcontextprotocol/registry/issues).

MCP servers **MUST** define a version string in `server.json`. For example:

```json server.json highlight={6} theme={null}
{
  "$schema": "https://static.modelcontextprotocol.io/schemas/2025-12-11/server.schema.json",
  "name": "io.github.username/email-integration-mcp",
  "title": "Email Integration",
  "description": "Send emails and manage email accounts",
  "version": "1.0.0",
  "packages": [
    {
      "registryType": "npm",
      "identifier": "@username/email-integration-mcp",
      "version": "1.0.0",
      "transport": {
        "type": "stdio"
      }
    }
  ]
}
```

The version string **MUST** be unique for each publication of the server. Once published, the version string (and other metadata) cannot be changed.

## Version Format

The MCP Registry recommends [semantic versioning](https://semver.org/), but supports any version string format. When a server is published, the MCP Registry will attempt to parse its version as a semantic version string for sorting purposes, and will mark the version as "latest" if appropriate. If parsing fails, the version will always be marked as "latest".

> [!WARNING]
>
> If a server uses semantic version strings but publishes a new version that does *not* conform to semantic versioning, the new version will be marked as "latest" even if it would otherwise be sorted before the semantic version strings.

As an error prevention mechanism, the MCP Registry prohibits version strings that appear to refer to ranges of versions.

| Example | Type | Guidance |
| - | - | - |
| `1.0.0` | semantic version | **Recommended** |
| `2.1.3-alpha` | semantic prerelease | **Recommended** |
| `1.0.0-beta.1` | semantic prerelease | **Recommended** |
| `3.0.0-rc.2` | semantic prerelease | **Recommended** |
| `2025.11.25` | semantic date | Recommended |
| `2025.6.18` | semantic date | Recommended **(⚠️Caution!⚠️)** |
| `2025.06.18` | non-semantic date | Allowed **(⚠️Caution!⚠️)** |
| `2025-06-18` | non-semantic date | Allowed |
| `v1.0` | prefixed version | Allowed |
| `^1.2.3` | version range | Prohibited |
| `~1.2.3` | version range | Prohibited |
| `>=1.2.3` | version range | Prohibited |
| `<=1.2.3` | version range | Prohibited |
| `>1.2.3` | version range | Prohibited |
| `<1.2.3` | version range | Prohibited |
| `1.x` | version range | Prohibited |
| `1.2.*` | version range | Prohibited |
| `1 - 2` | version range | Prohibited |
| `1.2 \|\| 1.3` | version range | Prohibited |

## Best Practices

### Use Semantic Versioning

Use [semantic versioning](https://semver.org/) for version strings.

### Align Server Version with Package Version

For local servers, align the server version with the underlying package version in order to prevent confusion:

```json server.json highlight={2,7} theme={null}
{
  "version": "1.2.3",
  "packages": [
    {
      "registryType": "npm",
      "identifier": "@my-username/my-server",
      "version": "1.2.3",
      "transport": {
        "type": "stdio"
      }
    }
  ]
}
```

If there are multiple underlying packages, use the server version to indicate the overall release version:

```json server.json highlight={2,7,15} theme={null}
{
  "version": "1.3.0",
  "packages": [
    {
      "registryType": "npm",
      "identifier": "@my-username/my-server",
      "version": "1.3.0",
      "transport": {
        "type": "stdio"
      }
    },
    {
      "registryType": "nuget",
      "identifier": "MyUsername.MyServer",
      "version": "1.0.0",
      "transport": {
        "type": "stdio"
      }
    }
  ]
}
```

### Align Server Version with Remote API Version

For remote servers with an API version, the server version should align with the API version:

```json server.json highlight={2,6} theme={null}
{
  "version": "2.1.0",
  "remotes": [
    {
      "type": "streamable-http",
      "url": "https://api.myservice.com/mcp/v2.1"
    }
  ]
}
```

### Use Prerelease Versions for Registry-only Updates

If you anticipate publishing a server multiple times *without* changing the underlying package or remote URL — for example, to update other parts of the metadata — use semantic prerelease versions:

```json server.json highlight={2} theme={null}
{
  "version": "1.2.3-1",
  "packages": [
    {
      "registryType": "npm",
      "identifier": "@my-username/my-server",
      "version": "1.2.3",
      "transport": {
        "type": "stdio"
      }
    }
  ]
}
```

> [!WARNING]
>
> According to semantic versioning, prerelease versions such as `1.2.3-1` are sorted before regular semantic versions such as `1.2.3`. Therefore, if you publish a prerelease version *after* its corresponding regular version, the prerelease version will **not** be marked as "latest".

## Aggregator Recommendations

MCP Registry aggregators **SHOULD**:

1. Attempt to interpret versions as semantic versions when possible
2. Use the following version comparison rules:
   * If one version is marked as "latest", treat it as later
   * If both versions are valid semantic versions, use semantic versioning comparison rules
   * If neither versions are valid semantic versions, compare published timestamp
   * If one version is a valid semantic version and the other is not, treat the semantic version as later